---
title: Claude Fable 5.1
url: https://platform.claude.com/docs/en/models/fable-5-1/overview
description: "Claude Fable 5.1 reference: lifecycle status, model IDs on every platform, context window, output limits, pricing, and migration resources. Claude Fable 5.1 is a legacy model, and Claude Fable 5.2 is the current Fable model."
---

**Legacy.** Released September 1, 2026.

Although Claude Fable 5.1 is still available, you should consider migrating to Claude Fable 5.2. [See Claude Fable 5.2](https://platform.claude.com/docs/en/models/fable-5-2/overview) · [Migrate to Claude Fable 5.2](https://platform.claude.com/docs/en/models/fable-5-2/migration-guide#migrating-from-claude-fable-5-1-to-claude-fable-5-2)

Model ID: `claude-fable-5-1`

Context window: 1M tokens · Max output: 128K tokens · Input pricing: $10 / MTok · Output pricing: $50 / MTok

[Announcement](https://www.anthropic.com/claude-fable-and-mythos-5-1)

## Claude Fable 5.1 and Claude Mythos 5.1

[Claude Mythos 5.1](https://platform.claude.com/docs/en/models/mythos-5-1/overview) offers the same capabilities only to organizations verified through Anthropic’s verification programs, such as the [Cyber Verification Program](https://support.claude.com/en/articles/14604842). It shares Claude Fable 5.1’s specifications and pricing. To request access, apply to the program that covers your use case, or contact your Anthropic, AWS, or Google Cloud account team.

## How it compares to the current lineup

| Model | Context | Max output | Price / MTok | Thinking | Default effort | Knowledge cutoff |
| :---- | :---- | :---- | :---- | :---- | :---- | :---- |
| [Claude Fable 5.2](https://platform.claude.com/docs/en/models/fable-5-2/overview) | 1M | 128K | $8 / $40 | Adaptive (always on) | `high` | Jun 2026 |
| **Claude Fable 5.1** (this model) | 1M | 128K | $10 / $50 | Adaptive (always on) | `high` | Jun 2026 |
| [Claude Opus 5.6](https://platform.claude.com/docs/en/models/opus-5-6/overview) | 1M | 128K | $4 / $20 | Adaptive (always on) | `medium` | Oct 2026 |
| [Claude Sonnet 5.6](https://platform.claude.com/docs/en/models/sonnet-5-6/overview) | 1M | 128K | $2 / $10 | Adaptive (always on) | `medium` | Oct 2026 |
| [Claude Haiku 5.5](https://platform.claude.com/docs/en/models/haiku-5-5/overview) | 1M | 128K | From $0.10 / $0.50 | Adaptive | `medium` | Jun 2026 |

* **Context:** 1M tokens is roughly 555k words or 2.5M Unicode characters on the current tokenizer (introduced with Claude Opus 4.7); models before it fit about 750k words in 1M tokens. 200k tokens is roughly 150k words.
* **Max output:** Synchronous Messages API limit. On the Message Batches API, Claude Opus 5.5, Claude Opus 5, Claude Sonnet 5.5, Claude Sonnet 5, Claude Haiku 5.5, Claude Opus 4.8, Claude Opus 4.7, Claude Opus 4.6, and Claude Sonnet 4.6 support up to 300k output tokens with the output-300k-2026-03-24 beta header.
* **Price / MTok:** Input / output, base price per million tokens. Batch API requests are 50% off; prompt caching reads cost 10% of the base input price (2.5% on Claude Fable 5.2, Claude Mythos 5.2, Claude Fable 5.1, and Claude Mythos 5.1, 5% on Claude Opus 5.6, Claude Opus 5.5, Claude Sonnet 5.6, and Claude Sonnet 5.5). See Pricing for the full list.
* **Thinking:** Adaptive thinking lets the model decide how much to think, steered by effort. Extended thinking is the manual budget\_tokens mode on earlier models.
* **Default effort:** The effort parameter’s default on the Claude API. Models without a value don’t support the parameter.
* **Knowledge cutoff:** Reliable knowledge cutoff: the date through which the model’s knowledge is most extensive and reliable.

## Specifications

### Model IDs

| Platform | Model ID |
| :---- | :---- |
| Claude API | `claude-fable-5-1` |
| [Amazon Bedrock](https://platform.claude.com/docs/en/build-with-claude/claude-in-amazon-bedrock) | `anthropic.claude-fable-5-1` |
| [Amazon Bedrock (bedrock-runtime)](https://platform.claude.com/docs/en/build-with-claude/claude-on-amazon-bedrock-legacy) | `global.anthropic.claude-fable-5-1` |
| [Claude Models on Google Cloud (Google managed)](https://platform.claude.com/docs/en/build-with-claude/claude-models-on-google-cloud/google-managed) | `claude-fable-5-1` |
| [Microsoft Foundry](https://platform.claude.com/docs/en/build-with-claude/claude-in-microsoft-foundry) | `claude-fable-5-1` |
| [Claude Platform on AWS](https://platform.claude.com/docs/en/build-with-claude/claude-platform-on-aws) | `claude-fable-5-1` |
| [Claude Models on Google Cloud (Anthropic managed)](https://platform.claude.com/docs/en/build-with-claude/claude-models-on-google-cloud/anthropic-managed) | `claude-fable-5-1` |

### Pricing

| Feature | Value |
| :---- | :---- |
| Input | $10 / MTok |
| Output | $50 / MTok |
| [5m cache write](https://platform.claude.com/docs/en/build-with-claude/prompt-caching) | $12.50 / MTok |
| [1h cache write](https://platform.claude.com/docs/en/build-with-claude/prompt-caching) | $20 / MTok |
| [Cache read](https://platform.claude.com/docs/en/build-with-claude/prompt-caching) | $0.25 / MTok |
| [Batch API](https://platform.claude.com/docs/en/build-with-claude/batch-processing) | 50% discount on input and output |

[Full price list](https://platform.claude.com/docs/en/about-claude/pricing)

### Capabilities

| Feature | Value |
| :---- | :---- |
| [Context window](https://platform.claude.com/docs/en/build-with-claude/context-windows) | 1M tokens |
| Max output | 128K tokens |
| [Thinking](https://platform.claude.com/docs/en/build-with-claude/thinking) | Adaptive (always on) |
| [Default effort](https://platform.claude.com/docs/en/build-with-claude/effort) | `high` |
| Input → output | Text and images → text |
| Reliable knowledge cutoff | Jun 2026 |
| Training data cutoff | Jun 2026 |

### Availability

| Feature | Value |
| :---- | :---- |
| [Status](https://platform.claude.com/docs/en/about-claude/model-deprecations) | Active (legacy) |
| Released | September 1, 2026 |
| Retirement | Not sooner than September 1, 2027 |
| Platforms | Claude API, [Amazon Bedrock](https://platform.claude.com/docs/en/build-with-claude/claude-in-amazon-bedrock), [Amazon Bedrock (bedrock-runtime)](https://platform.claude.com/docs/en/build-with-claude/claude-on-amazon-bedrock-legacy), [Claude Models on Google Cloud (Google managed)](https://platform.claude.com/docs/en/build-with-claude/claude-models-on-google-cloud/google-managed), [Microsoft Foundry](https://platform.claude.com/docs/en/build-with-claude/claude-in-microsoft-foundry), [Claude Platform on AWS](https://platform.claude.com/docs/en/build-with-claude/claude-platform-on-aws), [Claude Models on Google Cloud (Anthropic managed)](https://platform.claude.com/docs/en/build-with-claude/claude-models-on-google-cloud/anthropic-managed) |

## Resources

<CardGroup cols={3}>
  <Card title="Migrate to Claude Fable 5.2" icon="arrows-left-right" href="https://platform.claude.com/docs/en/models/fable-5-2/migration-guide#migrating-from-claude-fable-5-1-to-claude-fable-5-2">
    What changes when moving from Claude Fable 5.1 to Claude Fable 5.2.
  </Card>

  <Card title="Claude Fable 5.2" icon="arrow-right" href="https://platform.claude.com/docs/en/models/fable-5-2/overview">
    The current Fable model: overview, specs, and resources.
  </Card>

  <Card title="Prompting Claude Fable 5.1" icon="lightbulb" href="https://platform.claude.com/docs/en/build-with-claude/prompt-engineering/prompting-claude-fable-5-1">
    Model-specific prompting guidance for long-horizon and agentic work.
  </Card>

  <Card title="Preserved thinking" icon="brain" href="https://platform.claude.com/docs/en/build-with-claude/preserved-thinking">
    When this model’s thinking blocks stay usable: across model switches and across changes to the conversation.
  </Card>

  <Card title="Per-message effort" icon="sliders" href="https://platform.claude.com/docs/en/build-with-claude/effort-per-message">
    Change the effort level partway through a conversation without invalidating the prompt cache.
  </Card>

  <Card title="Refusals and fallback" icon="shield" href="https://platform.claude.com/docs/en/build-with-claude/refusals-and-fallback">
    Handle classifier refusals and retry on another Claude model.
  </Card>

  <Card title="Adaptive thinking" icon="brain" href="https://platform.claude.com/docs/en/build-with-claude/thinking/adaptive">
    The only thinking mode on Claude Fable 5.1. Steer depth with `effort`.
  </Card>
</CardGroup>

## Reference

<CardGroup cols={3}>
  <Card title="System prompt" icon="text" href="https://platform.claude.com/docs/en/release-notes/system-prompts/claude-fable-5-1">
    The system prompt Claude Fable 5.1 uses on claude.ai and the Claude apps.
  </Card>

  <Card title="System card" icon="file" href="https://www.anthropic.com/claude-fable-5-1-mythos-5-1-system-card">
    Safety evaluations and deployment decisions for Claude Fable 5.1 and Claude Mythos 5.1.
  </Card>

  <Card title="Pricing" icon="coins" href="https://platform.claude.com/docs/en/about-claude/pricing">
    Full price list, including batch discounts and prompt caching rates.
  </Card>

  <Card title="Model IDs and versioning" icon="fingerprint" href="https://platform.claude.com/docs/en/about-claude/models/model-ids-and-versions">
    How model IDs, aliases, and pinned snapshots work.
  </Card>

  <Card title="Model deprecations" icon="clock" href="https://platform.claude.com/docs/en/about-claude/model-deprecations">
    Lifecycle status and retirement commitments for every Claude model.
  </Card>
</CardGroup>